# Microsoft 365 connector
Source: https://claude.com/docs/connectors/microsoft/365

Connect SharePoint, OneDrive, Outlook, and Teams to Claude so it can search, analyze, and act on your Microsoft 365 information

The Microsoft 365 connector lets Claude search, analyze, and act on information across SharePoint, OneDrive, Outlook, and Teams, using the access your own Microsoft 365 account already has. It's available on [every Claude plan](https://claude.com/pricing): Free, Pro, Max, Ultra, Team, and Enterprise. Each kind of Microsoft account has its own requirements:

* **Work or school account**: your organization [sets up the connector](/docs/connectors/microsoft/365-setup) first. On Team and Enterprise plans, an Owner or Primary Owner adds it in Claude. On every plan, a Microsoft Entra Global Administrator approves it for your Microsoft organization.
* **Personal account**: on Free, Pro, Max, and Ultra plans, you can connect a personal Microsoft account, such as an Outlook.com, Hotmail, Live, or MSN account. It connects Outlook and OneDrive, and you don't need an administrator to set it up. Team and Enterprise plans support work or school accounts only.

> [!NOTE]
>
> In some settings, such as **Auto**, Claude can send mail and change files without asking you first. To approve each change yourself, see [Approve changes in Microsoft 365](#approve-changes-in-microsoft-365) before you start.

By the end of this page you have connected your own account and asked Claude a first question that draws on Microsoft 365.

> [!NOTE]
>
> These cases are covered on other pages:
>
> * **Setting up your organization**: see [Set up Microsoft 365 for your organization](/docs/connectors/microsoft/365-setup)
> * **Claude Desktop on third-party inference**: see [Connect to Microsoft 365](/docs/third-party/claude-desktop/connectors-m365)
> * **US government deployments**: see [Set up the Microsoft 365 connector](/docs/government/connectors/microsoft-365)

## Review what Claude can do

All access is delegated: Claude acts on your behalf and can read or change only what your Microsoft 365 account can already read or change.

### What Claude can do with a work or school Microsoft account

The table lists what Claude can do in each service with a work or school account. The write column applies only when [write actions](#write-actions) are on for your organization.

| Service | Read and search | Write |
| - | - | - |
| **SharePoint and OneDrive** | Search and analyze documents across SharePoint sites and OneDrive libraries | Create, update, copy, move, rename, and delete files in OneDrive and SharePoint |
| **Outlook** | Search email threads and email in your Archive folder, and find meeting times | Send mail, move messages to Deleted Items, and manage drafts, categories, mail filters, and automatic replies; create, update, and delete calendar events, and send invitations to attendees |
| **Teams Calendar** | Review meeting information and read meeting transcripts | None |
| **Teams Chat** | Read channel and chat discussions | Send chat and channel messages |

Claude can't change Teams settings or permissions.

By default, Microsoft doesn't let apps access Teams meeting transcripts. To let Claude read them, send a Teams administrator [the note on transcript access](https://support.claude.com/en/articles/12542951-set-up-the-microsoft-365-connector#h_0fe490eb1f).

For files and email that an organization blocks by label, see [Block content by sensitivity label](/docs/connectors/microsoft/365-setup#block-content-by-sensitivity-label).

### What Claude can do with a personal Microsoft account

On Free, Pro, Max, and Ultra plans, you can connect a personal Microsoft account. The table lists what Claude can do in each service with a personal account.

| Service | Read and search | Write |
| - | - | - |
| **OneDrive** | Search your own OneDrive, including shared items you've added to it | Create, update, move, rename, and delete files |
| **Outlook** | Search your email and calendar | Draft, send, and organize email, move messages to Deleted Items, manage calendar events, and send invitations to attendees |

A personal account doesn't include SharePoint, Teams, meeting transcripts, mail filters, automatic replies, shared mailboxes or calendars, or finding times when other people are free.

## Connect your account

You connect your Microsoft account once, and Claude can then use it in any conversation where you turn the connector on. To connect a personal Microsoft account on a Free, Pro, Max, or Ultra plan, use Claude on the web. Once you've connected Microsoft 365, you can also use it in Claude for iOS and Claude for Android. To connect, follow these steps:

**1. Open the Connectors directory**

Go to the [Connectors directory](https://claude.ai/customize/connectors) in claude.ai.

**2. Connect Microsoft 365**

Find **Microsoft 365** and select it to open its page. Then select the button that connects your account, such as **Connect** or **Add**.

**3. Sign in to Microsoft**

If you're asked which account to connect, select the option that matches your account, **Personal account** or **Work or school account**. Sign in with that account when prompted.

When sign-in finishes and you're back in Claude, Microsoft 365 is in [the list of your connectors](https://claude.ai/customize/connectors/yours), with no **Connect** button. To block individual tools, such as email search, or to disconnect, see [Manage or disconnect a connector](/docs/connectors/getting-started#manage-or-disconnect-a-connector).

> [!NOTE]
>
> When you disconnect a personal account, the permission you gave Claude stays active in your Microsoft account until you [remove it there](https://account.microsoft.com/privacy/app-access).

If you see "Your Microsoft Entra admin needs to grant consent for Microsoft 365.", send a Microsoft Entra administrator [Approve the connector in Microsoft Entra](/docs/connectors/microsoft/365-setup#approve-the-connector-in-microsoft-entra). After they approve it, connect again.

## Try the connector

In a conversation, select **+** at the lower left of the message box, find **Microsoft 365** under **Connectors** or **Plugins**, and turn it on. Then ask a question that needs Microsoft 365 data, or ask Claude to take an action such as sending an email or updating a file. Claude detects which tools it needs and uses them. For example, ask Claude:

* Find the Q4 strategic planning document in SharePoint
* Summarize email conversations about the product launch
* What discussions happened in Teams about the marketing campaign?
* Draft a reply to the latest email about the vendor contract
* Schedule a 30-minute sync with the design team next week

Examples that name SharePoint or Teams need a work or school account.

Claude's answer draws on the Microsoft 365 content it found. Requests that change something, such as the last two examples, need [write actions](#write-actions). With a work or school account, your administrators control them. Without write actions, Claude can still read and search.

### File types Claude can read

Claude can read files such as these in your OneDrive and, with a work or school account, in SharePoint:

* **Microsoft Office**: Word, Excel, and PowerPoint files, including the older `.doc`, `.xls`, and `.ppt` formats
* **PDF**
* **Plain text**: such as `.txt`, `.csv`, and `.json`

> [!NOTE]
>
> OneNote isn't supported. With a work or school account, notebooks show up in search results, but read attempts return a "mime type 'application/msonenote' is not allowed" error. To bring OneNote content into Claude, export pages or sections to Word or PDF in the same library.

### Shared mailboxes

With a work or school account, Claude can search a shared mailbox, or another person's mailbox, that you have delegate access to in Microsoft 365:

* **Name the mailbox**: give its email address in your request, for example "Search [support@example.com](mailto:support@example.com) for messages about the renewal"
* **Inbox-only access**: if your access covers the inbox and not the whole mailbox, Claude searches the inbox

### Archived email

Claude can search every folder in your primary Outlook mailbox, including its Archive folder. Claude doesn't search the separate Online Archive mailbox (also called the In-Place Archive), so messages that a retention policy has moved there won't appear in results. To work with one of those messages, move it back into a folder in your primary mailbox, or open it in Outlook and paste the content into your chat.

## Write actions

Claude can take actions in Outlook, OneDrive, SharePoint, and Teams, as listed in the write columns of [Review what Claude can do](#review-what-claude-can-do). Write actions are available in these ways:

* **Work or school account**: your administrators decide whether you have write actions. If Claude can't take an action you need, send an Owner or your Microsoft administrator [Choose what Claude can do](/docs/connectors/microsoft/365-setup#choose-what-claude-can-do).
* **Personal account**: write actions in Outlook and OneDrive are available once you connect

> [!NOTE]
>
> Claude can't attach files to the drafts it creates, forward a message that has attachments, or send a draft that has attachments. Forward or send those from Outlook.

Write actions are subject to per-user limits. Some email carries a message header identifying it as agent-initiated:

* **Work or school account**: when Claude sends an email, it includes the header. Teams messages, file writes, and calendar writes aren't tagged.
* **Personal account**: emails Claude sends, forwards, or drafts include the header. Drafts Claude didn't create and calendar invitations aren't tagged.

### Approve permissions added to the connector

If your organization approved the connector before Anthropic added a permission, requests that need it fail with a permission error. Send an Owner or your Microsoft administrator [the steps to approve added permissions](/docs/connectors/microsoft/365-setup#approve-permissions-added-to-the-connector).

## Approve changes in Microsoft 365

By default, Claude searches and reads without asking once connected. To approve each change yourself, such as sending mail or updating a file, check these settings before you ask for a change:

* **Permission mode**: if your message box has this setting, select **Manual**, which can also read **Manually approve**. In Claude for iOS and Android, select **+** to find it. In **Auto**, Claude can use a **Needs approval** tool without asking unless an automated check flags the action as risky, and new conversations can start in **Auto**. The check can miss risky actions. If you select **Skip all approvals** in Cowork, you lose that check too.
* **Tool permissions**: go to [your connectors](https://claude.ai/customize/connectors/yours), select **Microsoft 365**, and find **Tool permissions**. Select **Needs approval** for the tools that make changes. If you select **Always allow**, where you can choose it, Claude can use that tool without asking until you select **Needs approval** again. To turn a tool off, select **Blocked**.
* **Scheduled tasks**: each task has its own approval mode, so select **Manual** for a task that uses Microsoft 365. If you select **Allow for all scheduled runs** when Claude asks, later runs can use that tool without asking. To undo that, open the scheduled task, set it to **Manual**, and remove any approval under **Always allowed**.

> [!NOTE]
>
> If the message box shows **Chat** and **Cowork**, a conversation you start in **Chat** doesn't have **Permission mode**, and Claude follows the connector's **Tool permissions** there.

On Team and Enterprise plans, an Owner or Primary Owner can limit these choices. Claude can also still ask there before it makes a change, even at **Always allow** or in **Auto**.

When Claude asks, read the request and select **Allow once** to approve that change. Claude asks again next time.

## Troubleshooting

If something isn't working, start with the case that matches what you see.

> [accordion] Authentication failures
>
> If sign-in fails, work through these checks:
>
> * Confirm you chose the option that matches your account, **Personal account** or **Work or school account**. Each option accepts only that kind of account.
> * If you have a work or school account and weren't asked which account to connect, confirm you're signing in with that account. Team and Enterprise plans support work or school accounts only.
> * On Free, Pro, Max, and Ultra plans, if you have a personal Microsoft account and weren't asked which account to connect, make sure you're using Claude on the web. Microsoft 365 may also already be connected. To switch between a work or school account and a personal account, go to [your connectors](https://claude.ai/customize/connectors/yours), select **Microsoft 365**, then select **Disconnect**, on the page or in its three-dot menu, and connect again.
> * For a work or school account, also check that your Microsoft 365 license is active and review your organization's third-party app policies
> * If Microsoft keeps asking you to verify or sends you back to sign in, a Conditional Access policy may be blocking the connection. Ask your Microsoft Entra administrator to see [Conditional Access is blocking the connection](https://support.claude.com/en/articles/12542951-set-up-the-microsoft-365-connector#h_c7635fb6e2).
> * Try a different browser, or clear cookies and cache and sign in again

> [accordion] Documents not found
>
> If Claude can't find a document you know exists:
>
> * Confirm you can open the document directly in Microsoft 365
> * Make sure the document is stored in SharePoint or OneDrive, not only on your computer
> * Wait and retry for recently uploaded documents, which can take time to index
> * Search by the exact filename
> * With a work or school account, name the specific SharePoint site
> * If SharePoint's own search finds the document, ask your Microsoft 365 administrator to see [Claude doesn't find files that SharePoint search finds](https://support.claude.com/en/articles/12542951-set-up-the-microsoft-365-connector#h_cfbc8cb240) in the help center

> [accordion] Incomplete search results
>
> If results are partial or miss what you expected:
>
> * Be more specific about what you need
> * Specify locations and date ranges
> * Use exact phrases from the content
> * Break a complex request into simpler questions

## Next steps

* [Set up Microsoft 365 for your organization](/docs/connectors/microsoft/365-setup): add the connector, approve it in Microsoft Entra, and limit what Claude can do
* [Add a connector from the directory](/docs/connectors/getting-started#add-a-connector-from-the-directory): find a connector for another service in the directory and connect it
* [Connectors directory](/docs/connectors/directory): browse verified and community integrations