# Set up Microsoft 365 for your organization
Source: https://claude.com/docs/connectors/microsoft/365-setup

Set up the Microsoft 365 connector: add it for your organization, approve it in Microsoft Entra, and limit who can connect and what Claude can do.

With the Microsoft 365 connector, people in your organization can ask Claude about their Outlook, SharePoint, OneDrive, and Teams content. When write tools are on, Claude can also send mail or update files for them. On [Team and Enterprise plans](https://claude.com/pricing), an Owner adds the connector in Claude. A Microsoft Entra Global Administrator then approves it in Microsoft. The approval can cover permissions to change content, so [choose what Claude can do](#choose-what-claude-can-do) as soon as it's approved.

> [!NOTE]
>
> These cases are covered on other pages:
>
> * **Connecting your own account**: see [Microsoft 365 connector](/docs/connectors/microsoft/365)
> * **Personal Microsoft accounts**: see [What Claude can do with a personal Microsoft account](/docs/connectors/microsoft/365#what-claude-can-do-with-a-personal-microsoft-account)
> * **Claude Desktop on third-party inference**: see [Connect to Microsoft 365](/docs/third-party/claude-desktop/connectors-m365)
> * **US government deployments**: see [Set up the Microsoft 365 connector](/docs/government/connectors/microsoft-365)

## What your organization gets with Microsoft 365

Each person connects their own work or school account, and Claude acts as that person. Claude can reach or change only what that person's Microsoft 365 account can already reach or change. For example, someone who can open a project's SharePoint site can ask Claude to summarize the documents in it.

Claude searches SharePoint with that person's own permissions across your tenant, and you can't limit the connector to specific sites.

For what Claude can do in each service, see [Review what Claude can do](/docs/connectors/microsoft/365#review-what-claude-can-do).

## Who sets up Microsoft 365

Setup takes two roles, which one person can hold:

* **In Claude**: on Team and Enterprise plans, an Owner or Primary Owner adds the connector and limits its tools. On Enterprise plans, a member whose custom role sets **Libraries** to **Can manage** can add the connector and limit its tools too. Free, Pro, Max, and Ultra plans need no setup in Claude.
* **In Microsoft Entra**: on every plan, a Global Administrator approves the connector for your tenant, which is your organization in Microsoft Entra

Each person who connects also needs an active Microsoft 365 account in that tenant.

## Add the connector for your organization

On Team and Enterprise plans, add the connector before anyone connects. To add it, follow these steps:

**1. Find Microsoft 365**

Go to [**Organization settings > Connectors**](https://claude.ai/admin-settings/connectors). If you see **Add**, select it, then **All available**. Otherwise, open the directory from that page. Then find **Microsoft 365**.

**2. Add it for your organization**

Select an option such as **Connect for your team** or **Make available to org members**, which may be under **Admin**.

**3. Confirm the Microsoft Entra setup**

Read **Microsoft Entra Admin setup required**, select **I understand**, and continue.

**Microsoft 365** is then in your list on the **Connectors** page. Members can connect after a Global Administrator approves the connector. If you aren't one, send yours [Approve the connector in Microsoft Entra](#approve-the-connector-in-microsoft-entra).

## Approve the connector in Microsoft Entra

A Global Administrator approves the connector once for your tenant. If that person has a Claude account, they can approve it from Claude. If not, they can approve it in Microsoft Entra. If an Owner sent you a link from Claude, open the link, sign in, review the permissions, and accept.

> [!NOTE]
>
> Approval applies to your Microsoft tenant, not only to your Claude organization. Anyone in the tenant who has the connector in Claude can then connect a work account, on any Claude plan. To choose who can, see [Limit who can connect](#limit-who-can-connect).

### Approve from Claude

Follow these steps as the Global Administrator:

**1. Open the connector**

Go to the [Connectors directory](https://claude.ai/customize/connectors) and select **Microsoft 365**. Then select the button that connects your account, such as **Connect** or **Add**.

**2. Sign in to Microsoft**

If you're asked which account to connect, select **Work or school account**. Sign in with your administrator account.

**3. Approve for your organization**

Review the permissions that Microsoft lists. Select the checkbox that consents on behalf of your organization, and accept.

Your account is then connected, and other people in your tenant can connect without being asked to approve permissions.

### Approve without a Claude account

The connector uses two apps in your tenant, **M365 MCP Client for Claude** and **M365 MCP Server for Claude**. Follow these steps as the Global Administrator to add and approve both:

**1. Add the two apps**

Sign in to [Microsoft Graph Explorer](https://developer.microsoft.com/en-us/graph/graph-explorer). The requests need the `Application.ReadWrite.All` permission, so consent to it in Graph Explorer first. Then send this request to add **M365 MCP Client for Claude**:

```http theme={null}
POST https://graph.microsoft.com/v1.0/servicePrincipals

{"appId": "08ad6f98-a4f8-4635-bb8d-f1a3044760f0"}
```

Next, send this request to add **M365 MCP Server for Claude**:

```http theme={null}
POST https://graph.microsoft.com/v1.0/servicePrincipals

{"appId": "07c030f6-5743-41b7-ba00-0a6e85f37c17"}
```

**2. Open the admin consent links**

Replace `YOUR_TENANT_ID` in each link with the Directory (tenant) ID shown in **Entra admin center > Overview**. In your browser, open the link for **M365 MCP Client for Claude**:

```text theme={null}
https://login.microsoftonline.com/YOUR_TENANT_ID/adminconsent?client_id=08ad6f98-a4f8-4635-bb8d-f1a3044760f0
```

Then open the link for **M365 MCP Server for Claude**:

```text theme={null}
https://login.microsoftonline.com/YOUR_TENANT_ID/adminconsent?client_id=07c030f6-5743-41b7-ba00-0a6e85f37c17
```

**3. Review the permissions and accept**

The consent screen lists every permission the connector requests, including the ones that let Claude change content. Select **Accept** for each app.

**4. Confirm the approval**

Check the address bar of the page Microsoft sends you to. The approval succeeded when the address contains `admin_consent=True` and has no `error` parameter, even if the page itself shows an error.

When both apps are approved, tell the Owner that people can connect.

## Choose what Claude can do

Claude can use a Microsoft 365 tool when your tenant has approved the Microsoft permission the tool needs. On Team and Enterprise plans, you can also limit or block each tool in Claude. If you set no limit, members choose how Claude uses a tool, except where Anthropic limits or blocks it.

> [!NOTE]
>
> Write tools let Claude change content for your members, such as by sending email or editing files. In Team and Enterprise organizations that first added the connector after November 9, 2026, write tools are on by default. If your organization added it earlier, some or all write tools may already be on. [Check each tool's setting](#set-a-limit-for-each-tool) to see which ones.
>
> To keep Claude read-only, set each write tool to **Blocked**, including any added later.

### Check the Microsoft permissions

On Team and Enterprise plans, Claude can check which permissions your tenant has approved. Run the check after setup, and again when a tool fails with a permission error. To run it, follow these steps:

**1. Open the connector**

Go to [**Organization settings > Connectors**](https://claude.ai/admin-settings/connectors). Open the menu in the **Microsoft 365** row and select **See details**. If you see tabs, open **Tools** or **Configuration**.

**2. Test the permissions**

Select **Test permissions**. If a Microsoft sign-in window opens, sign in with your work or school account. If you see **All permissions approved**, the tools listed there have the permissions they need.

**3. Choose which tools to fix**

If tools are missing permissions, **Fix tool permissions** opens. If it doesn't, select **Review errors**. Keep the tools you want, set the rest to **Blocked**, and then select **Continue**. If you block them all, select **Done**.

**4. Get the permissions approved**

If you're a Microsoft administrator, select **Continue to Microsoft Entra** and accept the permissions there. Otherwise, select **Copy link** and send the message it copies to your Microsoft administrator. Either choice also saves the limits you set on the tools.

An approval can take a few minutes to show in Claude. To check it, select **Test permissions** again.

If the check can't run because your tenant hasn't approved the connector, select **Approve in Microsoft Entra**, or select **Copy link** and send it to your Microsoft administrator. That link covers both of the connector's apps.

### Approve permissions added to the connector

When Anthropic adds a permission to the connector, the feature that needs it fails with a permission error until your tenant approves the permission. For example, listing your teams fails until your tenant approves `Team.ReadBasic.All`. Reconnecting doesn't add the permission, because Microsoft [doesn't show a consent screen again once the tenant has approved the connector](https://learn.microsoft.com/en-us/entra/identity-platform/scopes-oidc#the-default-scope).

To approve only the permissions your tools need, an Owner can [check the Microsoft permissions](#check-the-microsoft-permissions) from Claude. To approve every permission the connector requests, a Global Administrator opens the link for **M365 MCP Server for Claude** in [Approve without a Claude account](#approve-without-a-claude-account) and accepts. Or they can select **Grant admin consent** on the app's **Permissions** page in the Entra admin center, which approves the same list. That page shows the permissions your tenant has already approved, so a missing one doesn't appear there.

### Set a limit for each tool

On Team and Enterprise plans, you can limit each tool for everyone in your organization. To set a limit, follow these steps:

**1. Open the connector**

Go to [**Organization settings > Connectors**](https://claude.ai/admin-settings/connectors). Open the menu in the **Microsoft 365** row and select **See details**. If you see tabs, open **Tools** or **Configuration**.

**2. Find the tools**

Find **Tool permission restrictions** or **Tool permissions**. If no tools are listed, connect your own Microsoft account first.

**3. Set each limit**

Select one of the buttons in a tool's row. Hover over a button to see its name:

* **Always allow**: members can choose how Claude uses the tool, as far as your other settings and Anthropic's limits allow, and in **Auto** Claude can use it without asking. If a member chose **Always allow** for the tool before, Claude can stop asking them right away.
* **Always ask** (previously **Needs approval**): in a conversation, Claude asks at least the first time it uses the tool, and members can't choose **Always allow** for it
* **Blocked**: Claude can't use the tool through this connector for any member

Members can choose something stricter for themselves. To turn on a tool that's blocked, select **Always ask** or **Always allow** for it. To undo your choice, select **X** (**Use connector default**) in the tool's row.

Scheduled tasks in the cloud may wait for approval or finish without a tool set to **Always ask**. To keep scheduled tasks from using a tool, select **Blocked**.

To tell members when Claude asks them first, share [Approve changes in Microsoft 365](/docs/connectors/microsoft/365#approve-changes-in-microsoft-365).

### Block content by sensitivity label

Sensitivity label blocking is available on Enterprise plans, with some exceptions. A Claude Owner or Primary Owner connects the organization's Microsoft Entra tenant and chooses Microsoft Purview sensitivity labels under [**Organization settings > Data and privacy**](https://claude.ai/admin-settings/data-privacy-controls). The connector then refuses Word, Excel, PowerPoint, PDF, and MP4 files in SharePoint and OneDrive, and Outlook email, with those labels, and items it checks whose label it can't determine, for everyone who connects with a work or school account from that tenant. If Microsoft reports no label for a labeled file, Claude can still read that file.

For the settings to check and what label blocking doesn't cover, see [Block files and email from Claude by sensitivity label](https://support.claude.com/en/articles/18549037) in the help center.

## Limit who can connect

After your tenant approves the connector, you can choose which people in it can connect. Follow these steps as a Microsoft Entra administrator:

**1. Open the app**

Go to the [Microsoft Entra admin center](https://entra.microsoft.com), open **Enterprise applications**, and select **M365 MCP Server for Claude**. If it isn't in the list, remove the application type filter.

**2. Assign people**

Under **Users and groups**, add the people or groups who can connect.

**3. Require assignment**

Open **Properties** and set **Assignment required?** to **Yes**.

**4. Repeat for the second app**

Do the same for **M365 MCP Client for Claude**, with the same people and groups.

To let everyone in your tenant connect again, set **Assignment required?** to **No** for both apps.

## Revoke a Microsoft permission

You can revoke permissions your tenant approved, such as the three Claude needs to start chats and send messages in Teams: `ChatMessage.Send`, `ChannelMessage.Send`, and `Chat.Create`.

> [!NOTE]
>
> Before you revoke a permission, check these points:
>
> * **Another permission can cover the same tool**: for example, Outlook search can keep working through `Mail.ReadWrite` after you revoke `Mail.Read`
> * **The admin consent links bring every permission back**: to undo a revoke, open a link or select **Grant admin consent**, which approve every permission the connector requests. Afterward, revoke again what you want to leave out.

Follow these steps as a Microsoft Entra administrator:

**1. Open the app's permissions**

Go to the [Microsoft Entra admin center](https://entra.microsoft.com), open **Enterprise applications**, and select **M365 MCP Server for Claude**. If it isn't in the list, remove the application type filter. Then open **Permissions**.

**2. Revoke the permission**

On the **Admin consent** tab, find the permission under **Microsoft Graph**. Open the menu next to it, select **Revoke permission**, and confirm.

This revokes the permission for your tenant. People listed on the **User consent** tab keep their own grants, which you remove with [Microsoft Graph or PowerShell](https://learn.microsoft.com/en-us/entra/identity/enterprise-apps/manage-application-permissions).

A tool that needs the permission can fail with an error, such as "Failed to call tool". On Team and Enterprise plans, to keep Claude from trying it, also [set the tool to **Blocked**](#set-a-limit-for-each-tool).

## Check your Microsoft 365 setup

Try the connector before you announce it, or ask a member to. To check your setup, follow these steps:

**1. Connect an account**

Follow [Connect your account](/docs/connectors/microsoft/365#connect-your-account) with a work or school account.

**2. Ask about something you can check**

Start a new conversation. Select **+**, find **Microsoft 365** under **Connectors** or **Plugins**, and turn it on. Then ask Claude to find a document you know is in SharePoint. Compare the answer with SharePoint.

**3. Try a write action**

If write tools are on, ask Claude, "Draft an email to myself, but don't send it." Then look for the draft in Outlook.

If Claude finds the document and the draft is in Outlook, send your members [Microsoft 365 connector](/docs/connectors/microsoft/365) so they can connect too. If either request fails on a Team or Enterprise plan, [check the Microsoft permissions](#check-the-microsoft-permissions).

## Remove Microsoft 365

To remove the connector for everyone in a Team or Enterprise organization, go to [**Organization settings > Connectors**](https://claude.ai/admin-settings/connectors), open the menu in the **Microsoft 365** row, and select the option that removes it, such as **Remove from your team** or **Remove from your organization**, then confirm. To bring it back, [add it again](#add-the-connector-for-your-organization) and check your tool limits.

## Next steps

* [Microsoft 365 connector](/docs/connectors/microsoft/365): connect an account, see what Claude can do, and choose when it asks first
* [Microsoft 365 connector security guide](https://support.claude.com/en/articles/12684923-microsoft-365-connector-security-guide): read how the connector handles sign-in, Conditional Access, and data
* [Set up the Microsoft 365 connector](https://support.claude.com/en/articles/12542951-set-up-the-microsoft-365-connector): check the changes to write tools, and troubleshoot the connector